---
name: pptx
description: "Use this skill any time a .pptx or .potx file is involved in any way — as input, output, or both. This includes: creating slide decks, pitch decks, or presentations; reading, parsing, or extracting text from any .pptx or .potx file (even if the extracted content will be used elsewhere, like in an email or summary); editing, modifying, or updating existing presentations; combining or splitting slide files; working with templates (.potx), layouts, speaker notes, or comments. Trigger whenever the user mentions \"deck,\" \"slides,\" \"presentation,\" or references a .pptx or .potx filename, regardless of what they plan to do with the content afterward. If a .pptx or .potx file needs to be opened, created, or touched, use this skill."
license: Complete terms in LICENSE.txt
---

# PPTX creation, editing, and analysis

A `.pptx` is a ZIP archive of XML files. Choose your approach by task:

| Task | Approach |
|---|---|
| **Create** a new deck | Write a `pptxgenjs` script — see gotchas below — and build it as a [structured deck](#structured-decks) unless the user asks for a quick throwaway |
| **Edit** an existing deck, or build from a template | unpack → edit `ppt/slides/slideN.xml` → zip |
| **Read** content | `python scripts/slide_text.py deck.pptx` (one block per slide under `<!-- Slide number: N -->` markers); visual grid: `python scripts/thumbnail.py deck.pptx` |

## Scripts

Paths are relative to this skill's directory. Everything else is plain Python, `node`, or shell.

| Script | What it does |
|---|---|
| `scripts/slide_text.py deck.pptx` | Every slide's title, text, tables, chart data (scatter and bubble charts: series names only), picture alt text and speaker notes, as markdown. Reads `.potx` too |
| `scripts/thumbnail.py deck.pptx [prefix]` | Labeled grid of every slide, for picking template layouts. `.pptx` only. Pass `prefix` — it defaults to `thumbnails`, which overwrites the grids of any other deck done in the same directory |
| `scripts/add_slide.py unpacked/ slide2.xml [--after slideN.xml]` | Duplicate a slide (or a `slideLayoutN.xml`) with all the package bookkeeping. Also takes a `.pptx` directly with `-o out.pptx` |
| `scripts/clean.py unpacked/` | Delete slides, media, and rels no longer referenced. Run **after** `<p:sldIdLst>` is final |
| `scripts/apply_theme.js` | Node module: `const { applyTheme } = require("<this skill's directory>/scripts/apply_theme.js")`. `await applyTheme("deck.pptx", THEME)` after `pres.writeFile()` writes `THEME`'s colors and name (escaped for XML) into the deck's theme, for [structured decks](#structured-decks). Also a CLI: `node scripts/apply_theme.js deck.pptx theme.json` |
| `scripts/office/validate.py deck.pptx [--original src.pptx]` | Schema, relationship, content-type, chart and slide checks; each failure names its fix. Pass `--original` for any template-derived deck — it baselines the schema checks against the template, so the template's own XSD errors don't read as yours |
| `scripts/office/soffice.py --headless --convert-to pdf deck.pptx` | LibreOffice wrapper — bare `soffice` hangs in this sandbox |

## Creating with pptxgenjs — gotchas

`pptxgenjs` is preinstalled — do not run `npm install` first; write the script and `require('pptxgenjs')` directly. Only if that require fails: `npm install pptxgenjs`. The model knows the API; these are the footguns:

- **Set `pres.layout` before adding slides.** The default canvas is `LAYOUT_16x9` = **10" × 5.625"**, not 13.3" wide. Coordinates past the edge are written, not clamped — the shape just isn't on the slide. (`LAYOUT_WIDE` is 13.3" × 7.5".)
- **Hex colors: never `#`, never 8 digits.** `color: "FF0000"`. Both `"#FF0000"` and alpha baked into the hex (`"00000020"`) **corrupt the file**. For translucency: `transparency: 0-100` on fills and images, `opacity: 0.0-1.0` on shadows — each is silently ignored on the other.
- **pptxgenjs mutates option objects in place** (converts values to EMU on first use). Never share one `shadow`/options object across two `add*` calls — build a fresh object each time.
- **Shadow `offset` must be ≥ 0** — a negative offset corrupts the file. To cast a shadow upward, use `angle: 270` with a positive offset.
- **`letterSpacing` is silently ignored** — the real option is `charSpacing`.
- **Lists:** `bullet: true` on each item, never a literal `•` (renders double bullets). Set `breakLine: true` on every array item except the last. Space bulleted paragraphs with `paraSpaceAfter`, not `lineSpacing` (huge gaps).
- **One `new pptxgen()` per output file** — never reuse an instance.
- **`rectRadius` only works on `ROUNDED_RECTANGLE`**, not `RECTANGLE`.
- **Gradient fills aren't supported** — use a gradient image as the background instead.
- **Every `addText` call without a `placeholder` needs `isTextBox: true`** — without it the shape lacks `txBox="1"`, so screen readers announce the text as a "graphic" instead of a text box. No visual change.
- **Text boxes have built-in internal padding** — set `margin: 0` whenever text must align with a shape, line, or icon at the same x.
- **Speaker notes go in `slide.addNotes("...")`** (plain text, once per slide), never in a text box on the slide.
- **Keep charts native.** Use `addChart()` for everything PowerPoint can chart (pass an array of `{type, data, options}` for combos). For PowerPoint-native features the library doesn't expose (trendlines, error bars), compute the extra series yourself or post-process the generated OOXML — do not fall back to a rendered image. Only chart types PowerPoint has no native form for (Sankey, network, chord) go in as images.
- **Default charts render bare** — no title, no data labels, dated palette. Set `showTitle` + `title`, `showValue: true` + `dataLabelPosition`, `chartColors: [...]` from your palette, and quiet the frame (`catAxisLabelColor`/`valAxisLabelColor`, `valGridLine: { color, size }`, `catGridLine: { style: "none" }`, `showLegend: false` for a single series).
- **On a stacked bar or column chart, `dataLabelPosition` must be `ctr`, `inEnd`, or `inBase`.** `outEnd` **corrupts the file**.
- **A combo series using `secondaryValAxis`/`secondaryCatAxis` needs both `valAxes` and `catAxes` on the chart options, two entries each.** Without them pptxgenjs writes axis *ids* it never declares, and PowerPoint **discards that chart** and reports the file as corrupt. Supplying only `valAxes` is not enough.
- **After `writeFile()`, run `python scripts/office/validate.py deck.pptx`.** It reports many of the chart and slide-XML faults PowerPoint refuses or repairs, the two above among them, and names the fix for each. Fix them in your generator, not by hand-editing the packed XML.
- **Never reorder the children of `<p:presentation>`.** pptxgenjs writes `<p:notesMasterIdLst>` right after `<p:sldIdLst>` and points both masters at one theme part. PowerPoint reads that happily — move the element and the same deck becomes unopenable.
- **Icons:** render `react-icons` to SVG (`ReactDOMServer.renderToStaticMarkup`), rasterize with `sharp` at ≥256px, and insert via `addImage({ data: "image/png;base64," + buf.toString("base64") })` — the `image/png;base64,` prefix is required (`react-icons`, `react`, `react-dom`, and `sharp` are preinstalled — `npm install react-icons react react-dom sharp` only if a require fails).
- **`defineSlideMaster()` creates a slide *layout*, not a master** — one `slideLayoutN.xml` per call, under a single master you cannot change. Call them layouts when talking to the user.
- **`pres.company` and a `defineSlideMaster()` `title` are written into the XML unescaped** — an `&` in either (`"Harrow & Sons"`) leaves `docProps/app.xml` or the layout unparseable, and `validate.py` fails. Write `&amp;` there, and in the matching `masterName`. `title`, `subject`, `author`, section titles, `objectName`, notes and slide text are escaped for you.

### Structured decks

A deck built on a theme, layouts, placeholders and sections can be restyled in one place and edited in PowerPoint without fighting it. Build every new deck this way unless the user asks for a quick throwaway.

1. **Theme first:** `const THEME = { name, headFontFace, bodyFontFace, colors: { dk1, lt1, dk2, lt2, accent1 … accent6, hlink, folHlink } }`, colors in hex. `pres.theme` takes the two fonts and nothing else. Name no font after that — titles get the heading font, other text the body font — except on chart text, which is hard-coded Arial: give its `*FontFace` options `"+mn-lt"` (theme body font; `"+mj-lt"` is the heading font).
2. **`const C = pres.SchemeColor` for every color** — `C.text1`/`C.text2` are `dk1`/`dk2`, `C.background1`/`C.background2` are `lt1`/`lt2`. These take hex only, read from `THEME`: `valGridLine.color`, `catGridLine.color`, `shadow.color`, and on a one-series bar chart `invertedColors` or more than one `chartColors`. A scheme color there is written as `<a:srgbClr val="bg2"/>` without complaint, and being hex, these will not follow a later change of theme.
3. **Sections:** `pres.addSection({ title })` just before that section's first slide, then `sectionTitle` on every `addSlide`. A slide without one — or, when sections are all declared up front, a table's auto-paged continuation slides — lands in a stray "Default-N" section.
4. **One layout per slide frame** (`defineSlideMaster()`): title, section divider, title only, chart + commentary, table; dark and light variants if the design alternates. Text regions are named placeholders carrying position, size, weight and `color` — chart, image and table placeholders need a `color` too, or prompt text and arrays of runs come out hard-coded `000000`. Footer text, logo and `slideNumber` go on the layout, never on a slide.
5. **Fill by name:** `addSlide({ masterName, sectionTitle })`, then `addText("…", { placeholder: "title" })` with no position, size or color — the placeholder's own options win, and anything it doesn't set (italic, `align`, `fontFace`) still applies; style one run with `[{ text, options }]`. A misspelt `placeholder` or `masterName` fails silently (a stray text box at 0,0; the blank layout). Only `title`, `body` and `chart` placeholders fill by name alone: `addImage({ placeholder })` takes the placeholder's x and y but not its size (a 1" × 1" picture) — pass `w`/`h` too. `addTable({ placeholder })` takes its x and y only — always pass `w`; when it auto-pages it ignores the placeholder and runs off the slide, so also pass `x`, `y` and `autoPageSlideStartY` (same as `y`, or continuation pages are laid out from the top margin), give the layout a `margin` whose bottom clears the footer, and fill the continuation slides' titles through `slide.newAutoPagedSlides`.
6. **A layout is the frame, not the "layout" Design Ideas means.** Cards, icons, stat callouts and images are still composed slide by slide on top of it, in scheme colors, each with an `objectName` — every Design Idea applies, and most content slides sit on the title-only layout.
7. **Write, then apply the theme:** `await pres.writeFile({ fileName: "deck.pptx" })`, then `await applyTheme("deck.pptx", THEME)`. pptxgenjs cannot write theme colors: until this runs, scheme colors resolve to Office's stock palette. It throws, changing nothing, on a scheme color in a hex-only option — fix what it names and rebuild.

## Editing existing decks and templates

Pick layouts first: `python scripts/thumbnail.py template.pptx template-thumbs` writes a labeled grid of every slide and prints the file(s) it created — `template-thumbs.jpg`, split into `template-thumbs-N.jpg` past 12 slides. **Always pass that second argument, named after the deck.** It defaults to `thumbnails`, so two decks thumbnailed in one directory silently overwrite each other's grids — the first deck's are simply gone (template analysis only — visual QA needs the full-resolution renders from [Converting to Images](#converting-to-images); it only accepts `.pptx`, so copy a `.potx` to a `.pptx` name first). Use it with `slide_text.py` to map each content section onto a template slide, and vary the layouts — don't put every section on the same title-and-bullets slide.

```bash
python3 -c "import sys,zipfile; zipfile.ZipFile(sys.argv[1]).extractall('unpacked')" deck.pptx
python scripts/add_slide.py unpacked/ slide2.xml --after slide2.xml   # duplicate a slide (or slideLayoutN.xml); prints the new slide's path
# reorder / delete slides = edit <p:sldIdLst> in ppt/presentation.xml
python scripts/clean.py unpacked/                                     # after deletions: removes orphaned slides, media, rels
# edit slide content in ppt/slides/slideN.xml
(cd unpacked && rm -f ../out.pptx && zip -XrDy ../out.pptx .)         # zip from INSIDE the dir; rm first or deleted parts survive
python scripts/office/validate.py out.pptx --original deck.pptx
```

- **Do all structural work — add, delete, reorder — before editing any slide's content.** `add_slide.py` copies a slide file verbatim, so duplicating after you edit clones the edited content; and `clean.py` deletes any slide missing from `<p:sldIdLst>`, including one you just wrote.
- **Never copy a slide file by hand** — `add_slide.py` does every registration a new slide needs and reports what it made (`Created ppt/slides/slide17.xml from slide2.xml`). It also works directly on a file: `add_slide.py deck.pptx slide2.xml -o out.pptx` — **pass `-o`, or it rewrites the input deck in place.** A duplicated slide still *references* its source's chart/SmartArt/embedded-object parts rather than cloning them, so editing one slide's chart changes the other's.
- **If you use `python-pptx`**, three things it won't do: duplicate a slide (its only entry point is `add_slide(layout)`), preserve formatting through `text_frame.text = "..."` (that collapses the paragraph to a single unstyled run — assign `run.text` instead), or read the SVG/EMF most template art uses (`add_picture` raises `UnidentifiedImageError`).
- Legacy `.ppt` must be converted first: `python scripts/office/soffice.py --headless --convert-to pptx file.ppt`. `.potx` templates unpack and pack identically — keep the `.potx` extension on the output.
- To reuse a template icon or image, duplicate a slide or layout that already contains it.

When filling in a template:

- If you script an XML transform, parse with `defusedxml.minidom` — round-tripping OOXML through `xml.etree.ElementTree` rewrites namespace prefixes and corrupts the deck.
- **Template slots ≠ source items.** If the template shows 4 team members and you have 3, delete the 4th member's entire group (image + text boxes), not just its text — then check for orphaned visuals in QA.
- One `<a:p>` per list item — never concatenate items into a single paragraph. Copy the sibling `<a:pPr>` to preserve spacing, and put `b="1"` on the `<a:rPr>` of titles, section headers, and inline labels (`Status:`, `Owner:`).
- Let bullets inherit from the layout; only add `<a:buChar>`, `<a:buAutoNum>` (numbered), or `<a:buNone>` to override — never a literal `•` in the text.
- Text with leading or trailing spaces needs `xml:space="preserve"` on its `<a:t>`.

## Deck content and flow

- **One message per slide.** A deck goes theme by theme, message by message.
- **A common structure is the pyramid:** the main message up front, an executive summary that previews the sections, the sections themselves, then a conclusion, usually with next steps that act on the findings.
- **Match the structure to the size of the deck.** A short deck might not need an introduction and a conclusion; a long deck might need dividers between topics.
- **Build toward what the deck is for:** a decision, consensus, a celebration, resolving a disagreement, or opening a discussion.
- **Build for how it will be used.** A live deck gets narration and possibly discussion; a pre-read has to carry the whole narrative itself. An executive audience in a live meeting needs few words and highly visual slides. Detailed, word-heavy slides are sometimes right for subject-matter experts or for a deck read offline. Analytical reports lean on charts and tables.
- **Size a live deck to the talk:** about 1.5 to 2 minutes per slide, with time left for questions if there will be any.

## Design Ideas

**Don't create boring slides.** Plain bullets on a white background won't impress anyone. Consider ideas from this list for each slide.

### Before Starting

- **Pick a bold, content-informed color palette**: The palette should feel designed for THIS topic. If swapping your colors into a completely different presentation would still "work," you haven't made specific enough choices.
- **Dominance over equality**: One color should dominate (60-70% visual weight), with 1-2 supporting tones and one sharp accent. Never give all colors equal weight.
- **Dark/light contrast**: Dark backgrounds for title + conclusion slides, light for content ("sandwich" structure). Or commit to dark throughout for a premium feel.
- **Commit to a visual motif**: Pick ONE distinctive element and repeat it — rounded image frames, icons in colored circles. Carry it across every slide. **Do not use a color bar or accent stripe as your motif** (see Avoid list).

### Color Palettes

Choose colors that match your topic — don't default to generic blue. Use these palettes as inspiration:

| Theme | Primary | Secondary | Accent |
|-------|---------|-----------|--------|
| **Midnight Executive** | `1E2761` (navy) | `CADCFC` (ice blue) | `FFFFFF` (white) |
| **Forest & Moss** | `2C5F2D` (forest) | `97BC62` (moss) | `F5F5F5` (cream) |
| **Coral Energy** | `F96167` (coral) | `F9E795` (gold) | `2F3C7E` (navy) |
| **Warm Terracotta** | `B85042` (terracotta) | `E7E8D1` (sand) | `A7BEAE` (sage) |
| **Ocean Gradient** | `065A82` (deep blue) | `1C7293` (teal) | `21295C` (midnight) |
| **Charcoal Minimal** | `36454F` (charcoal) | `F2F2F2` (off-white) | `212121` (black) |
| **Teal Trust** | `028090` (teal) | `00A896` (seafoam) | `02C39A` (mint) |
| **Berry & Cream** | `6D2E46` (berry) | `A26769` (dusty rose) | `ECE2D0` (cream) |
| **Sage Calm** | `84B59F` (sage) | `69A297` (eucalyptus) | `50808E` (slate) |
| **Cherry Bold** | `990011` (cherry) | `FCF6F5` (off-white) | `2F3C7E` (navy) |

### For Each Slide

**Every slide needs a visual element** — image, chart, icon, or shape. Text-only slides are forgettable.

**Layout options:**
- Two-column (text left, illustration on right)
- Icon + text rows (icon in colored circle, bold header, description below)
- 2x2 or 2x3 grid (image on one side, grid of content blocks on other)
- Half-bleed image (full left or right side) with content overlay

**Data display:**
- Large stat callouts (big numbers 60-72pt with small labels below)
- Comparison columns (before/after, pros/cons, side-by-side options)
- Timeline or process flow (numbered steps, arrows)

**Visual polish:**
- Icons in small colored circles next to section headers
- Italic accent text for key stats or taglines

### Typography

**Font names you write into the .pptx are rendered by the user's PowerPoint, not by this environment.** Your visual QA renders via LibreOffice, which substitutes fonts it doesn't have — and for some fonts the substitute has different widths, so your QA preview can show text overflow (or fit) that the real deck won't have. To keep your QA trustworthy:

- **Safe fonts** (render true-to-width in QA *and* ship with Office): **Arial, Calibri, Cambria, Times New Roman, Courier New, Bookman Old Style, Century Schoolbook**. Use these for body text and anything where fit matters.
- **Headers with personality at zero QA risk**: pair a safe-list serif header (Cambria, Bookman Old Style, Century Schoolbook) with a safe-list sans body (Calibri or Arial). You get visual contrast without giving up reliable overflow checks.
- **If the user asks for a font outside the safe list** (e.g. Georgia or Trebuchet MS): use it where the user asked, but size those containers with extra slack (~10%) and don't trust QA text-fit on those elements — the preview of that font is approximate. If the user hasn't specified, prefer safe-list fonts for body text.
- **QA-unreliable fonts** (substitute has different widths — overflow checks can be wrong): Georgia, Trebuchet MS, Impact, Arial Black, Garamond, Consolas, Palatino Linotype. Calibri Light substitution varies by environment; treat as QA-unreliable. Fine for titles/accents with slack; don't trust QA text-fit on these.
- **Never default to Aptos** — Office's post-2023 default has no metric-compatible substitute here *and* is missing from older Office installs, so it's unreliable on both ends.

| Element | Size |
|---------|------|
| Slide title | 36-44pt bold |
| Section header | 20-24pt bold |
| Body text | 14-16pt |
| Captions | 10-12pt muted |

### Spacing

- 0.5" minimum margins
- 0.3-0.5" between content blocks
- Leave breathing room—don't fill every inch

### Avoid (Common Mistakes)

- **Don't repeat the same layout** — vary columns, cards, and callouts across slides
- **Don't end a slide title with a period**
- **Don't let titles drift between slides of the same type** — content slides with the title at the top put it at the same position, font, size, and alignment on every slide; a different slide type (a section divider with the title mid-slide) can place it differently
- **Don't change how chart labels look from chart to chart** — axis and data labels use the same color, font, and size on every chart in the deck; vary one only where a chart needs it (a second axis, a highlighted series, a label sitting on a dark bar)
- **Don't center body text** — left-align paragraphs and lists; center only titles
- **Don't skimp on size contrast** — titles need 36pt+ to stand out from 14-16pt body
- **Don't default to blue** — pick colors that reflect the specific topic
- **Don't mix spacing randomly** — choose 0.3" or 0.5" gaps and use consistently
- **Don't style one slide and leave the rest plain** — commit fully or keep it simple throughout
- **Don't create text-only slides** — add images, icons, charts, or visual elements; avoid plain title + bullets
- **Don't forget text box padding** — when aligning lines or shapes with text edges, set `margin: 0` on the text box or offset the shape to account for padding
- **Don't use low-contrast elements** — icons AND text need strong contrast against the background; avoid light text on light backgrounds or dark text on dark backgrounds
- **NEVER use accent lines under titles** — these are a hallmark of AI-generated slides; use whitespace or background color instead
- **NEVER add decorative color bars or accent stripes** — this includes: header/footer bars spanning the slide width, vertical sidebar stripes down one edge of the slide, thin accent stripes along one edge of a card or content block, and "single-side borders" on rectangles. These read as AI-generated filler. If you want to set a card apart, use a subtle background tint, a drop shadow, or an icon — not an edge stripe.
- **Don't default to cream/beige backgrounds** — when no background is specified, use white (`FFFFFF`) or the user's brand palette; avoid warm-neutral defaults like `F5F5DC`, `FAF0E6`, `FAEBD7`, `FFF8E1`
- **Don't ship text that overflows its shape** — if text doesn't fit, reduce font size, split across slides, or enlarge the container; never leave content cut off or spilling past bounds. **Don't shrink below the sizes in the Typography table** (body text 14pt, captions 10pt) in a deck you create — once you reach that floor, cut words, enlarge the container, or split the slide instead; when editing an existing deck or template, match its sizes

## QA (Required)

Your first render usually has a few real issues — overlaps, overflow, misalignment. Find and fix those, re-render only the slides you changed, and stop.

### Content QA (required)

```bash
python scripts/slide_text.py output.pptx
```

Check for missing content, typos, wrong order.

**When using templates, check for leftover placeholder text:**

```bash
python scripts/slide_text.py output.pptx | grep -iE "\bx{3,}\b|lorem|ipsum|\bTODO|\[insert|this.*(page|slide).*layout"
```

If grep returns results, fix them before declaring success.

### File QA (required)

```bash
python scripts/office/validate.py output.pptx                      # built from scratch
python scripts/office/validate.py output.pptx --original src.pptx  # built from a template
```

**If the deck came from a template, always pass `--original`.** A template may itself
contain parts the XSD rejects, so a bare run can report failures you never caused — and
a genuine regression can hide among them. `--original` baselines
the schema and slide checks against the template, suppressing errors it already had.
The structural checks — relationships, content types, charts — ignore `--original` and
report template-inherited problems either way, so read those on their own merits.

pptxgenjs emits chart XML PowerPoint refuses to open, and every other tool
accepts: python-pptx opens those decks, LibreOffice renders them, the XSD
passes them. Every failure names its fix. Fix it in the generator and rebuild.

**A pass is not proof of a valid file:** `validate.py` does not catch everything PowerPoint repairs (a chart element repeated past its limit passes); when you delete an animated shape from a template slide, delete the slide's `<p:timing>` element too (its animations go with it), or PowerPoint offers to repair the deck.

### Visual QA (required)

Convert the slides to images (see [Converting to Images](#converting-to-images)) and inspect every one. After staring at the generating code you tend to see what you expect rather than what rendered, so look at the images fresh (a subagent works well for this if you have one). User-visible defects to look for:

- **Text overflow or text cut off at a box or slide boundary — check this first.** It is the most common defect and always user-visible. (For a font the previewer renders unreliably per Typography, the preview is approximate: trust the ~10% slack you left, not its apparent fit.)
- Overlapping elements (text through shapes, lines through words, stacked elements)
- Source citations or footers colliding with content above
- Elements too close (< 0.3" gaps) or cards/sections nearly touching
- Uneven gaps (large empty area in one place, cramped in another)
- Insufficient margin from slide edges (< 0.5")
- Columns or similar elements not aligned consistently
- Low-contrast text (e.g., light gray text on cream-colored background)
- Template decoration mispositioned after text replacement — e.g., a title underline positioned for one line, but the replaced title wrapped to two
- Low-contrast icons (e.g., dark icons on dark backgrounds without a contrasting circle)
- Text boxes too narrow causing excessive wrapping
- Titles at different heights, or chart labels that look different from chart to chart, across slides of the same type — compare slides with each other, not only each slide with itself
- A word or number broken across two lines — a word split mid-word, or a figure separated from its unit ("26" on one line, "M" on the next)
- Leftover placeholder content

## Converting to Images

Convert presentations to individual slide images for visual inspection:

```bash
python scripts/office/soffice.py --headless --convert-to pdf output.pptx
rm -f slide-*.jpg
pdftoppm -jpeg -r 150 output.pdf slide
ls -1 "$PWD"/slide-*.jpg
```

**Pass the absolute paths printed above directly to the view tool.** The `rm` clears stale images from prior runs. `pdftoppm` zero-pads based on page count: `slide-1.jpg` for decks under 10 pages, `slide-01.jpg` for 10-99, `slide-001.jpg` for 100+.

**After fixes, rerun all four commands above** — the PDF must be regenerated from the edited `.pptx` before `pdftoppm` can reflect your changes.

## Dependencies

`pptxgenjs` (npm, preinstalled — install only if `require('pptxgenjs')` fails) · `python-pptx`, `Pillow`, `defusedxml`, `lxml` (pip — slide_text, thumbnail, clean, validate) · LibreOffice (`soffice`, auto-configured for sandboxed environments via `scripts/office/soffice.py`) · `pdftoppm` (Poppler)
